# Hooks

Claude Code hook examples, one folder per hook. Each folder contains the hook script(s), the `settings.json` snippet that registers it, and a README based on [`_template/README.md`](../../_template/README.md) explaining what it does, why we wrote it and what to watch out for.

Coming soon:

- A hook setup that reads your `CLAUDE.md` and points out rules that would be more reliable as hooks.

See the [Claude Code hooks documentation](https://docs.claude.com/en/docs/claude-code/hooks) for how hooks work.
